# Shared accumulator snapshot fixtures

Table-test cases for the streaming accumulator — the code that folds a stream
of `message_*` / `content_block_*` events into the same message the
non-streaming endpoint returns. These files are **byte-identical across every
Anthropic SDK**.

Each case is a pair of files sharing a basename under `ga/` (the
`/v1/messages` stream) or `beta/` (the beta stream):

- **`<case>.txt`** — the captured raw HTTP streaming response, verbatim: a
  status line, the response headers, a blank line, then the
  `text/event-stream` body (`event:`/`data:` frames, including `ping` and
  `message_stop`). This is what `curl -N -D - .../v1/messages` writes to a
  file. Tests replay it through a mock transport and consume it via the SDK's
  real streaming entrypoint, so the whole path is exercised — HTTP, SSE
  decoding, the stream wrapper, response headers, and accumulation.
- **`<case>.json`** — the expected accumulated message in non-streaming shape.

Tests assert the expected message is a **deep subset** of the accumulated one:

- expected object: every key must be present in the actual and match
  recursively
- expected array: same length, matched element-wise
- expected scalar: must equal the actual
- expected `null`: wildcard — matches any encoding of "no value" (JSON null,
  an absent key, or a language's zero value)

## `util/`

`util/` is a placeholder for the upcoming assertion-helper package — case
discovery, capture parsing, and the deep-subset assertions that the primary
tests will use. Its API is under design; only a stub lives here for now.
